# merchant-agent/runtime-agent-sdk (package `merchant_agent_sdk`)

The merchant agent on the [Claude Agent SDK](https://pypi.org/project/claude-agent-sdk/).
The SDK runs the loop, caching, and skill loading; this package supplies the same static
prompt, skills, tool contracts, and executor as `../runtime-messages-api/`, and an
approving console. Choose it when your host consumes a finished turn and the SDK's loop is
what you build on.

```
                 Claude Code CLI, started by the SDK
                 loop · caching · Skill tool reading .claude/skills/<flow>/SKILL.md
                            │  mcp__merchant__* calls
                            ▼
   your process   merchant_tools.py: in-process MCP server over MerchantToolExecutor
                  agent.py: make_options() builds the options; run_turn() sends and collects
                  MerchantBackend: MockRetailMerchant by default; yours in production
```

## Setup

`scripts/install.sh` installs this package with its dependencies;
`claude-agent-sdk` bundles the CLI it starts. Credentials: `ANTHROPIC_API_KEY`, or an
already authenticated Claude Code installation. Other platforms: `docs/deployment.md`.

## Run

```bash
python merchant-agent/runtime-agent-sdk/main.py                        # chat with the mock store
python merchant-agent/runtime-agent-sdk/main.py --once "how did last week go"
```

The console prints the reply, each presentation payload as JSON, the tools called, and
the cost. In interactive mode it is the approval host: after each turn it asks `y/N` for
every change the turn staged, and `apply_change` succeeds only for a change approved at
that prompt. `--no-host-approval` sets `require_host_approval=False`, so an approval typed
into the chat applies the change; `--once` has no prompt to ask on, so what it stages
stays staged. In code:

```python
from claude_agent_sdk import ClaudeSDKClient
from merchant_agent_sdk import make_options, run_turn

options, toolset = make_options(backend=MyMerchantBackend())     # backend defaults to the mock
async with ClaudeSDKClient(options=options) as client:
    result = await run_turn(client, "Mark down the slow movers", toolset=toolset)
    result.text          # the reply
    result.ui            # [{"component": ..., "payload": ...}] to render
    result.tool_calls    # tool names in call order
    for change in toolset.pending_host_approvals():              # staged, no mark yet
        if operator_approved(change):                            # your surface
            toolset.host_approve(change.change_id)               # then ask the agent to apply it
            ...
            toolset.host_clear(change.change_id)                 # and clear the mark once that turn returns
```

`make_options` also takes `config`, `session_id`, `merchant_id`, `operator`, `max_turns`, and
`skills_dir` (a project's own skills directory in place of `../skills`); `operator` is what the
backend stamps on the changes this conversation stages. The toolset it returns holds the
session's provenance state, the approval marks, and an in-memory `MemoryStore`; a host with
durable memory constructs `MerchantToolset(memory_store=...)` itself and builds the options the
way `agent.py` does.

## What is reused

- Skills: `ensure_project_skills` links `../skills/*` into this directory's gitignored
  `.claude/skills/`, and the options allow the `Skill` tool for those names. The static
  prompt from `merchant_agent.prompt` carries the same index, plus `SKILL_TOOL_ADAPTER`
  (`commerce_common/agent_sdk.py`), which points the model at `Skill` instead of `load_skill`.
- Tools: `merchant_tools.py` registers every contract in `merchant_agent.tools.registry`
  except `load_skill` and `run_analysis`, descriptions and schemas included, and executes
  each call through `MerchantToolExecutor`. The options allow-list those names under
  `permission_mode="dontAsk"` and mount no built-in tool besides `Skill` (plus `Task`, the
  delegation transport, when analysis is enabled).
- Backend: any `MerchantBackend`, passed to `make_options`.

## What differs from the Messages API runtime

- **UI arrives after the turn.** Presentation payloads, including a staged change's preview
  card, are returned in `result.ui`; staged changes are read from
  `toolset.pending_host_approvals()` rather than a stream event.
- **Earlier models are grounded by the host.** `run_turn` runs the reads the grounding rules
  call for and appends the results to the message, and sends the staging reminder as a
  second pass when a change request ends with nothing staged.
- **Turn close is a hook.** On an earlier model, a post-tool-batch hook ends the turn on its
  chips; on an older CLI the model writes a closing line instead.
- **Analysis is a subagent.** With `enable_analysis` on, `run-analysis` runs over the read
  tools in its own context; the analysis budgets on the config do not apply to it.
- **No Merchant context block.** Store context arrives in tool results (`get_business_snapshot`,
  `recall_memories`), and one tool description is adapted to say so.
- **Not applied here.** Memory extraction (call `toolset.memory`) and `thinking_mode` (the
  effort is passed as `options.effort`).
- **No stray context.** `make_options` stops the CLI from loading any `CLAUDE.md` above the
  working directory.
- **Messages go as written.** `make_options` sets `verbatim_prompts` and turns file mentions
  off, so the CLI sends user text to the model unchanged.
- **Platform selection.** The CLI's environment; see [`docs/deployment.md`](../../docs/deployment.md).

## Tests

`pytest merchant-agent/runtime-agent-sdk/tests` calls the registered tools in-process
with a scripted client and needs no credentials; the suite also compares the registered
tool surface with `merchant_agent.tools.registry` and the subagent's tools with
`ANALYSIS_READ_TOOLS`, so this package cannot drift behind the core.
